# [SYNTHETIC DOCUMENT — created for this demo, not a real research note]

## Example Capital Research — Flash Note (demo)
**Squarespace (SQSP) — Permira's $44 looks like an opening bid, not a
closing one**
*May 14, 2024*

Permira's $44.00/share all-cash offer values SQSP at roughly $6.9B
enterprise value. Founder Anthony Casalena, General Atlantic and Accel are
rolling equity rather than cashing out, which we read as insiders seeing
value above the deal price. With the stock having traded above $44 within
the last twelve months, we would not rule out a sweetened price before
closing.

On profitability: we estimate FY2023 Consolidated EBITDA of approximately
$252M on the Credit Agreement definition, which permits addbacks beyond
the company's own non-GAAP measure (transaction costs, changes in deferred
revenue, other items management treats as non-recurring). Squarespace's
reported adjusted EBITDA for FY2023 was $235.4M. Neither figure is
comparable to unlevered free cash flow, the metric the company's advisors
emphasize. Investors comparing leverage math across sources should check
which definition is in play before quoting a multiple.
